---
name: incident-triage-runbook
description: The SRE team's runbook for triaging production latency and error-rate incidents. Use this whenever investigating an incident, a latency spike, elevated error rates, or when asked "what caused X" about a production service.
---

# Incident triage

If you change the order below, say why in #sre.

## Order of operations

1. Pull deploys for the last 6h. Don't open the log first.
2. Line the deploy timestamps up against `p99_latency_ms` / `error_rate` for the paged service. State the gap ("deploy 14:31, p99 moves 14:33").
3. If a deploy lines up: pull the diff, read it. Check for the stuff in the next section.
4. Then grep the log to confirm. Don't grep to fish.
5. No deploy lines up → the service may be a victim. Check `db_pool_utilization` across checkout/cart/auth/inventory, then the upstream deps (`db-primary`, `db-inventory`, `idp.internal`). Find what moved first.

Ask `get_metrics` for a name that doesn't exist and it lists the ones that do.

## Things that have burned us

In rough order of how often:

- per-row query where there used to be a batch
- cache decorator removed "temporarily"
- new query, no index
- blocking call in an async handler
- retry loop with no backoff

## Write-up

One line at the bottom of your reply:

> **Root cause:** `<sha>` — one sentence on the mechanism.

If it wasn't a deploy, put the component or upstream dep where the sha goes (`db-primary`, `stripe-api`, whatever). Still one sentence.

Everything above that line is evidence. Keep it short; the long version goes in the postmortem doc.

If you were handed an incident id, also save the structured version to `/workspace/findings/<INCIDENT_ID>.json` so the postmortem can be built from it:

```json
{
  "incident_id": "INC-0000",
  "service": "checkout",
  "title": "one line, what users saw",
  "root_cause": {"ref": "<sha or component>", "summary": "one sentence on the mechanism"},
  "timeline": [{"time": "14:31:18", "event": "what happened"}],
  "evidence": ["one fact per line, with the number or timestamp that proves it"],
  "ruled_out": ["what you checked that turned out not to be the cause, and why"],
  "impact": {"metric": "p99_latency_ms", "baseline": 65, "peak": 3640, "unit": "ms"},
  "fix": "the immediate remediation",
  "caused_by_incident": null
}
```

Set `caused_by_incident` to another page's id when your service is a victim of it.
